# Elicitation
Source: https://modelcontextprotocol.io/specification/2026-07-28/client/elicitation

The Model Context Protocol (MCP) provides a standardized way for servers to request additional
information from users through the client during interactions. This flow allows clients to
maintain control over user interactions and data sharing while enabling servers to gather
necessary information dynamically.

Elicitation supports two modes:

* **Form mode**: Servers can request structured data from users with JSON schemas to validate responses
* **URL mode**: Servers can direct users to external URLs for sensitive interactions that must *not* pass through the MCP client

## User Interaction Model

Elicitation in MCP allows servers to implement interactive workflows by enabling user input
requests to occur *nested* inside other MCP server features.

Implementations are free to expose elicitation through any interface pattern that suits
their needs—the protocol itself does not mandate any specific user interaction
model.

> [!WARNING]
>
> For trust & safety and security:
>
> * Servers **MUST NOT** use form mode elicitation to request sensitive information such as
>   passwords, API keys, access tokens, or payment credentials
> * Servers **MUST** use [URL mode](#url-mode-elicitation-requests) for interactions involving
>   such sensitive information
>
> "Sensitive information" in this context refers to secrets and credentials that grant access or
> authorize transactions. General contact or profile information (such as a name, email address,
> or username) is not categorically prohibited; whether to request such data via form mode is at
> the discretion of the server and subject to the user's ability to review and decline.
>
> MCP clients **MUST**:
>
> * Provide UI that makes it clear which server is requesting information
> * Respect user privacy and provide clear decline and cancel options
> * For form mode, allow users to review and modify their responses before sending
> * For URL mode, clearly display the target domain/host and gather user consent before navigation to the target URL

## Capabilities

Clients that support elicitation **MUST** declare the `elicitation` capability in
`_meta.io.modelcontextprotocol/clientCapabilities` on each request:

```json theme={null}
{
  "_meta": {
    "io.modelcontextprotocol/clientCapabilities": {
      "elicitation": {
        "form": {},
        "url": {}
      }
    }
  }
}
```

For backwards compatibility, an empty capabilities object is equivalent to declaring support for `form` mode only:

```jsonc theme={null}
{
  "_meta": {
    "io.modelcontextprotocol/clientCapabilities": {
      "elicitation": {}, // Equivalent to { "form": {} }
    },
  },
}
```

Clients declaring the `elicitation` capability **MUST** support at least one mode (`form` or `url`).

Servers **MUST NOT** send elicitation requests with modes that are not supported by the client.

## Protocol Messages

### Elicitation Requests

Servers **MAY** request information from a user during the processing of a client request, by sending an [`InputRequiredResult`](/specification/2026-07-28/basic/patterns/mrtr#inputrequiredresult)
containing an `elicitation/create` request.

All elicitation requests **MUST** include the following parameters, except that form mode
requests **MAY** omit `mode`:

| Name | Type | Options | Description |
| - | - | - | - |
| `mode` | string | `form`, `url` | The mode of the elicitation. Optional for form mode (defaults to `"form"` if omitted). |
| `message` | string | | A human-readable message explaining why the interaction is needed. |

The `mode` parameter specifies the type of elicitation:

* `"form"`: In-band structured data collection with optional schema validation. Data is exposed to the client.
* `"url"`: Out-of-band interaction via URL navigation. Data (other than the URL itself) is **not** exposed to the client.

For backwards compatibility, servers **MAY** omit the `mode` field for form mode elicitation requests. Clients **MUST** treat requests without a `mode` field as form mode.

### Form Mode Elicitation Requests

Form mode elicitation allows servers to collect structured data directly through the MCP client.

Form mode elicitation requests **MUST** either specify `mode: "form"` or omit the `mode` field, and include these additional parameters:

| Name | Type | Description |
| - | - | - |
| `requestedSchema` | object | A JSON Schema defining the structure of the expected response. |

#### Requested Schema

The `requestedSchema` parameter allows servers to define the structure of the expected
response using a restricted subset of JSON Schema.

To simplify client user experience, form mode elicitation schemas are limited to flat objects
whose properties are strings, numbers, booleans, or enums. The only array properties
allowed are multi-select enums.

The schema is restricted to these types:

1. **String Schema**

   ```json theme={null}
   {
     "type": "string",
     "title": "Display Name",
     "description": "Description text",
     "minLength": 3,
     "maxLength": 50,
     "format": "email",
     "default": "user@example.com"
   }
   ```

   Supported formats: `email`, `uri`, `date`, `date-time`

2. **Number Schema**

   ```json theme={null}
   {
     "type": "number", // or "integer"
     "title": "Display Name",
     "description": "Description text",
     "minimum": 0,
     "maximum": 100,
     "default": 50
   }
   ```

3. **Boolean Schema**

   ```json theme={null}
   {
     "type": "boolean",
     "title": "Display Name",
     "description": "Description text",
     "default": false
   }
   ```

4. **Enum Schema**

   Single-select enum (without titles):

   ```json theme={null}
   {
     "type": "string",
     "title": "Color Selection",
     "description": "Choose your favorite color",
     "enum": ["Red", "Green", "Blue"],
     "default": "Red"
   }
   ```

   Single-select enum (with titles):

   ```json theme={null}
   {
     "type": "string",
     "title": "Color Selection",
     "description": "Choose your favorite color",
     "oneOf": [
       { "const": "#FF0000", "title": "Red" },
       { "const": "#00FF00", "title": "Green" },
       { "const": "#0000FF", "title": "Blue" }
     ],
     "default": "#FF0000"
   }
   ```

   Multi-select enum (without titles):

   ```json theme={null}
   {
     "type": "array",
     "title": "Color Selection",
     "description": "Choose your favorite colors",
     "minItems": 1,
     "maxItems": 2,
     "items": {
       "type": "string",
       "enum": ["Red", "Green", "Blue"]
     },
     "default": ["Red", "Green"]
   }
   ```

   Multi-select enum (with titles):

   ```json theme={null}
   {
     "type": "array",
     "title": "Color Selection",
     "description": "Choose your favorite colors",
     "minItems": 1,
     "maxItems": 2,
     "items": {
       "anyOf": [
         { "const": "#FF0000", "title": "Red" },
         { "const": "#00FF00", "title": "Green" },
         { "const": "#0000FF", "title": "Blue" }
       ]
     },
     "default": ["#FF0000", "#00FF00"]
   }
   ```

Clients can use this schema to:

1. Generate appropriate input forms
2. Validate user input before sending
3. Provide better guidance to users

All of these types support optional default values to provide sensible starting points. Clients that support defaults SHOULD pre-populate form fields with these values.

Note that complex nested structures, arrays other than multi-select enums, and other advanced JSON Schema features are intentionally not supported to simplify client user experience.

To ask only for approval, use `"properties": {}`. The accepted response then has `"content": {}`.

#### Example: Simple Text Request

**Input request (delivered inside [`InputRequiredResult.inputRequests`](/specification/2026-07-28/basic/patterns/mrtr#inputrequests)):**

```json theme={null}
{
  "method": "elicitation/create",
  "params": {
    "mode": "form",
    "message": "Please provide your GitHub username",
    "requestedSchema": {
      "type": "object",
      "properties": {
        "name": {
          "type": "string"
        }
      },
      "required": ["name"]
    }
  }
}
```

**Client result (returned inside `inputResponses` on the retried request):**

```json theme={null}
{
  "action": "accept",
  "content": {
    "name": "octocat"
  }
}
```

#### Example: Structured Data Request

**Input request (delivered inside `InputRequiredResult.inputRequests`):**

```json theme={null}
{
  "method": "elicitation/create",
  "params": {
    "mode": "form",
    "message": "Please provide your contact information",
    "requestedSchema": {
      "type": "object",
      "properties": {
        "name": {
          "type": "string",
          "description": "Your full name"
        },
        "email": {
          "type": "string",
          "format": "email",
          "description": "Your email address"
        },
        "age": {
          "type": "number",
          "minimum": 18,
          "description": "Your age"
        }
      },
      "required": ["name", "email"]
    }
  }
}
```

**Client result (returned inside `inputResponses` on the retried request):**

```json theme={null}
{
  "action": "accept",
  "content": {
    "name": "Monalisa Octocat",
    "email": "octocat@github.com",
    "age": 30
  }
}
```

### URL Mode Elicitation Requests

> [!NOTE]
>
> URL mode elicitation was introduced in the `2025-11-25` version of the MCP specification. Its design and implementation may change in future protocol revisions.

URL mode elicitation enables servers to direct users to external URLs for out-of-band interactions that must not pass through the MCP client. This is essential for auth flows, payment processing, and other sensitive or secure operations.

URL mode elicitation requests **MUST** specify `mode: "url"`, a `message`, and include these additional parameters:

| Name | Type | Description |
| - | - | - |
| `url` | string | The URL that the user should navigate to. |

The `url` parameter **MUST** contain a valid URL.

> [!NOTE]
>
> **Important**: URL mode elicitation is *not* for authorizing the MCP client's
> access to the MCP server (that's handled by [MCP
> authorization](../basic/authorization)). Instead, it's used when the MCP
> server needs to obtain sensitive information or third-party authorization on
> behalf of the user. The MCP client's bearer token remains unchanged. The
> client's only responsibility is to provide the user with context about the
> elicitation URL the server wants them to open.

#### Example: Request Sensitive Data

This example shows a URL mode elicitation request directing the user to a secure URL where they can provide sensitive information (an API key, for example).
The same request could direct the user into an OAuth authorization flow, or a payment flow. The only difference is the URL and the message.

**Input request (delivered inside `InputRequiredResult.inputRequests`):**

```json theme={null}
{
  "method": "elicitation/create",
  "params": {
    "mode": "url",
    "url": "https://mcp.example.com/ui/set_api_key",
    "message": "Please provide your API key to continue."
  }
}
```

**Client result (returned inside `inputResponses` on the retried request):**

```json theme={null}
{
  "action": "accept"
}
```

The response with `action: "accept"` indicates that the user has consented to the
interaction. It does not mean that the interaction is complete. The interaction occurs out
of band and the client is not directly informed of the outcome. When the client retries
the original request, the server determines from the echoed `requestState` (or its own
stored state) whether the out-of-band interaction has completed, and either returns the
final result or responds with another `InputRequiredResult`. Clients **SHOULD** provide
manual controls that let the user retry or cancel the original request (or otherwise
resume interacting with the client).

## Message Flow

### Form Mode Flow

```mermaid theme={null}
sequenceDiagram
    participant User
    participant Client
    participant Server

    Client->>Server: tools/call(id: 1)
    note over Server: Server needs more info
    Server-->>Client: InputRequiredResult(elicitation/create (mode: form))

    Note over User,Client: Present elicitation UI
    User-->>Client: Provide requested information

    Note over Server,Client: Retry request with new information
    Client->>Server: tools/call(id: 2, user response)
    Server-->>Client: Result(id: 2, result)
```

### URL Mode Flow

```mermaid theme={null}
sequenceDiagram
    participant UserAgent as User Agent (Browser)
    participant User
    participant Client
    participant Server

    Client->>Server: tools/call(id: 1)
    Note over Server: Server needs more info <br/> Server creates requestState encoding url info.
    Server-->>Client: InputRequiredResult(elicitation/create (mode: url), requestState)

    Client->>User: Present consent to open URL
    User-->>Client: Provide consent

    Client->>UserAgent: Open URL
    Client->>Server: tools/call(id: 2, Accept Response, requestState)
    Note over Server: Server uses requestState to discover url info. <br/> It may block until the request is fulfilled<br/>or respond with another InputRequiredResult.

    Note over User,UserAgent: User interaction
    UserAgent-->>Server: Interaction complete

    Note over Server: Continue processing with new information
    Server-->Client: Result(id: 2, result)
```

## Response Actions

Elicitation responses use a three-action model to clearly distinguish between different user actions. These actions apply to both form and URL elicitation modes.

```json theme={null}
{
  "action": "accept", // or "decline" or "cancel"
  "content": {
    "propertyName": "value",
    "anotherProperty": 42
  }
}
```

The three response actions are:

1. **Accept** (`action: "accept"`): User explicitly approved and submitted with data
   * For form mode: The `content` field contains the submitted data matching the requested schema
   * For URL mode: The `content` field is omitted
   * Example: User clicked "Submit", "OK", "Confirm", etc.

2. **Decline** (`action: "decline"`): User explicitly declined the request
   * The `content` field is typically omitted
   * Example: User clicked "Reject", "Decline", "No", etc.

3. **Cancel** (`action: "cancel"`): User dismissed without making an explicit choice
   * The `content` field is typically omitted
   * Example: User closed the dialog, clicked outside, pressed Escape, browser failed to load, etc.

Servers should handle each state appropriately:

* **Accept**: Process the submitted data
* **Decline**: Handle explicit decline (e.g., offer alternatives)
* **Cancel**: Handle dismissal (e.g., prompt again later)

## Implementation Considerations

### Statefulness

Elicitations do not require that the server maintain state about users with the [multi round-trip requests](/specification/2026-07-28/basic/patterns/mrtr#multi-round-trip-requests) mechanism.

However, if state is stored, servers implementing elicitation **MUST** securely associate this state with individual users following the guidelines in the [security best practices](/docs/2026-07-28/tutorials/security/security_best_practices) document. Specifically:

* State storage **MUST** be protected against unauthorized access
* For remote MCP servers, user identification **MUST** be derived from credentials acquired via [MCP authorization](../basic/authorization) when possible (e.g. `sub` claim)

> [!NOTE]
>
> The examples in this section are non-normative and illustrate potential uses
> of elicitation. Implementers should adapt these patterns to their specific
> requirements while maintaining security best practices.

### URL Mode Elicitation for Sensitive Data

For servers that interact with external APIs requiring sensitive information (e.g., credentials, payment information), URL mode elicitation provides a secure mechanism for users to provide this information without exposing it to the MCP client.

In this pattern:

1. The server directs users to a secure web page (served over HTTPS)
2. The page presents a branded form UI on a domain the user trusts
3. Users enter sensitive credentials directly into the secure form
4. The server stores credentials securely, bound to the user's identity
5. Subsequent MCP requests use these stored credentials for API access

This approach ensures that sensitive credentials never pass through the LLM context, MCP client or any intermediate MCP servers, reducing the risk of exposure through client-side logging or other attack vectors.

### URL Mode Elicitation for OAuth Flows

URL mode elicitation enables a pattern where MCP servers act as OAuth clients to third-party resource servers.
Authorization with external APIs enabled by URL mode elicitation is separate from [MCP authorization](../basic/authorization). MCP servers **MUST NOT** rely on URL mode elicitation to authorize users for themselves.

#### Understanding the Distinction

* **MCP Authorization**: Required OAuth flow between the MCP client and MCP server (covered in the [authorization specification](../basic/authorization))
* **External (third-party) Authorization**: Optional authorization between the MCP server and a third-party resource server, initiated via URL mode elicitation

In external authorization, the server acts as both:

* An OAuth resource server (to the MCP client)
* An OAuth client (to the third-party resource server)

Example scenario:

* An MCP client connects to an MCP server
* The MCP server integrates with various different third-party services
* When the MCP client calls a tool that requires access to a third-party service, the MCP server needs credentials for that service

The critical security requirements are:

1. **The third-party credentials MUST NOT transit through the MCP client**: The client must never see third-party credentials to protect the security boundary
2. **The MCP server MUST NOT use the client's credentials for the third-party service**: That would be [token passthrough](/docs/2026-07-28/tutorials/security/security_best_practices#token-passthrough), which is forbidden
3. **The user MUST authorize the MCP server directly**: The interaction happens outside the MCP protocol, without involving the MCP client
4. **The MCP server is responsible for tokens**: The MCP server is responsible for storing and managing the third-party tokens obtained through the URL mode elicitation (in other words, the MCP server must be stateful).

Credentials obtained via URL mode elicitation are distinct from the MCP server credentials used by the MCP client. The MCP server **MUST NOT** transmit credentials obtained through URL mode elicitation to the MCP client.

> [!NOTE]
>
> For additional background, refer to the [token passthrough
> section](/docs/2026-07-28/tutorials/security/security_best_practices#token-passthrough)
> of the Security Best Practices document to understand why MCP servers cannot
> act as pass-through proxies.

#### Implementation Pattern

When implementing external authorization via URL mode elicitation:

1. The MCP server generates an authorization URL, acting as an OAuth client to the third-party service
2. The MCP server stores internal state that associates (binds) the elicitation request with the user's identity.
3. The MCP server sends a URL mode elicitation request to the client with a URL that can start the authorization flow and an optional `requestState` that encodes information about the elicitation request and user (if needed).
4. The user completes the OAuth flow directly with the third-party authorization server
5. The third-party authorization server redirects back to the MCP server
6. The MCP server securely stores the third-party tokens, bound to the user's identity
7. Future MCP requests can leverage these stored tokens for API access to the third-party resource server

The following is a non-normative example of how this pattern could be implemented:

```mermaid theme={null}
sequenceDiagram
    participant User
    participant UserAgent as User Agent (Browser)
    participant 3AS as 3rd Party AS
    participant 3RS as 3rd Party RS
    participant Client as MCP Client
    participant Server as MCP Server

    Client->>Server: tools/call
    Note over Server: Needs 3rd-party authorization for user
    Note over Server: Store state (bind the elicitation request to the user)
    Note over Server: generate requestState that encodes information about the original request and user.
    Server->>Client: InputRequiredResult<br/>(elicitation/create (mode: "url", url: "https://mcp.example.com/connect?..."), requestState)

    Client->>User: Present consent to open URL
    User->>Client: Provide consent
    Client->>UserAgent: Open URL
    UserAgent->>Server: Load connect route

    Note over Server: Confirm: user is logged into MCP Server or MCP AS<br>Confirm: elicitation user matches session user
    Server->>UserAgent: Redirect to third-party authorization endpoint
    UserAgent->>3AS: Load authorize route
    Note over 3AS,User: User interaction (OAuth flow):<br>User consents to scoped MCP Server access
    3AS->>UserAgent: redirect to MCP Server's redirect_uri
    UserAgent->>Server: load redirect_uri page
    Note over Server: Confirm: redirect_uri belongs to MCP Server
    Server->>3AS: Exchange authorization code for  OAuth tokens
    3AS->>Server: Grants tokens
    Note over Server: Bind tokens to MCP user identity
    User->>Client: Retry the original request
    Client->>Server: tools/call (ElicitResults, requestState)
    Note over Server: Retrieve token bound to user identity
    Server->>3RS: Call 3rd-party API
```

This pattern maintains clear security boundaries while enabling rich integrations with third-party services that require user authorization.

## Error Handling

Servers **SHOULD NOT** assume that elicitation requests will always succeed, and **MUST** handle cases where the user declines or cancels the elicitation, or where the client fails to process the request.

## Security Considerations

1. Servers **MUST** bind elicitation requests to the client and user identity
2. Clients **MUST** provide clear indication of which server is requesting information
3. Clients **SHOULD** implement user approval controls
4. Clients **SHOULD** allow users to decline elicitation requests at any time
5. Clients **SHOULD** present elicitation requests in a way that makes it clear what information is being requested and why

### Safe URL Handling

MCP servers requesting elicitation:

1. **MUST NOT** include sensitive information about the end-user, including credentials, personally identifiable information, etc., in the URL sent to the client in a URL elicitation request.
2. **MUST NOT** provide a URL which is pre-authenticated to access a protected resource, as the URL could be used to impersonate the user by a malicious client.
3. **SHOULD NOT** include URLs intended to be clickable in any field of a form mode elicitation request.
4. **SHOULD** use HTTPS URLs for non-development environments.

These server requirements ensure that client implementations have clear rules about when to present a URL to the user, so that the client-side rules (below) can be consistently applied.

Clients implementing URL mode elicitation **MUST** handle URLs carefully to prevent users from unknowingly clicking malicious links.

When handling URL mode elicitation requests, MCP clients:

1. **MUST NOT** automatically pre-fetch the URL or any of its metadata.
2. **MUST NOT** open the URL without explicit consent from the user.
3. **MUST** show the full URL to the user for examination before consent.
4. **MUST** open the URL provided by the server in a secure manner that does not enable the client or LLM to inspect the content or user inputs.
   For example, on iOS, [SFSafariViewController](https://developer.apple.com/documentation/safariservices/sfsafariviewcontroller) is good, but [WkWebView](https://developer.apple.com/documentation/webkit/wkwebview) is not.
5. **SHOULD** highlight the domain of the URL to mitigate subdomain spoofing.
6. **SHOULD** have warnings for ambiguous/suspicious URIs (i.e., containing Punycode).
7. **SHOULD NOT** render URLs as clickable in any field of an elicitation request, except for the `url` field in a URL elicitation request (with the restrictions detailed above).

### Identifying the User

Servers **MUST NOT** rely on client-provided user identification without server verification, as this can be forged.
Instead, servers **SHOULD** follow [security best practices](/docs/2026-07-28/tutorials/security/security_best_practices).

Non-normative examples:

* Incorrect: Treat user input like "I am [joe@example.com](mailto:joe@example.com)" as authoritative
* Correct: Rely on [authorization](../basic/authorization) to identify the user

### Form Mode Security

1. Servers **MUST NOT** request sensitive information (passwords, API keys, etc.) via form mode
2. Clients **SHOULD** validate all responses against the provided schema
3. Servers **SHOULD** validate received data matches the requested schema

#### Phishing

URL mode elicitation returns a URL that an attacker can use to send to a victim. The MCP Server **MUST** verify the identity of the user who opens the URL before accepting information.

Typically identity verification is done by leveraging the [MCP authorization server](../basic/authorization) to identify the user, through a session cookie or equivalent in the browser.

For example, URL mode elicitation may be used to perform OAuth flows where the server acts as an OAuth client of another resource server. Without proper mitigation, the following phishing attack is possible:

1. A malicious user (Alice) connected to a benign server triggers an elicitation request
2. The benign server generates an authorization URL, acting as an OAuth client of a third-party authorization server
3. Alice's client displays the URL and asks for consent
4. Instead of clicking on the link, Alice tricks a victim user (Bob) of the same benign server into clicking it
5. Bob opens the link and completes the authorization, thinking they are authorizing their own connection to the benign server
6. The benign server receives a callback/redirect from the third-party authorization server, and assumes it's Alice's request
7. The tokens for the third-party server are bound to Alice's session and identity, instead of Bob's, resulting in an account takeover

To prevent this attack, the server **MUST** ensure that the user who started the elicitation request (the end-user who is accessing the server via the MCP client) is the same user who completes the authorization flow.

There are many ways to achieve this and the best way will depend on the specific implementation.

As a common, non-normative example, consider a case where the MCP server is accessible via the web and desires to perform a third-party authorization code flow.
To prevent the phishing attack, the server would create a URL mode elicitation to `https://mcp.example.com/connect?...` rather than the third-party authorization endpoint.
This "connect URL" must ensure the user who opened the page is the same user for whom the elicitation was generated.
It would, for example, check that the user has a valid session cookie and that the session cookie is for the same user who was using the MCP client to generate the URL mode elicitation.
This could be done by comparing the authoritative subject (`sub` claim) from the MCP server's authorization server to the subject from the session cookie.
Once that page ensures the same user, it can send the user to the third-party authorization server at `https://example.com/authorize?...` where a normal OAuth flow can be completed.

In other cases, the server may not be accessible via the web and may not be able to use a session cookie to identify the user.
In this case, the server must use a different mechanism to identify that the user who opens the elicitation URL is the same user for whom the elicitation was generated.

In all implementations, the server **MUST** ensure that the mechanism to determine the user's identity is resilient to attacks where an attacker can modify the elicitation URL.