# Roots
Source: https://modelcontextprotocol.io/specification/2026-07-28/client/roots

> [!WARNING]
>
> **Deprecated**: The Roots feature is deprecated as of protocol version
> `2026-07-28`
> ([SEP-2577](https://github.com/modelcontextprotocol/modelcontextprotocol/pull/2577)).
> Under the [feature lifecycle policy](/community/feature-lifecycle), it remains
> in the specification for at least twelve months after this revision's release
> before it becomes eligible for removal. New implementations **SHOULD NOT**
> adopt it; existing implementations **SHOULD** migrate to passing directories
> or files via tool parameters, resource URIs, or server configuration. See the
> [deprecated features registry](/specification/2026-07-28/deprecated).

The Model Context Protocol (MCP) provides a standardized way for clients to expose
filesystem "roots" to servers. Roots inform servers about the directories and files the
client considers relevant, so that servers can focus their operations accordingly. They
are informational guidance rather than an access-control mechanism. The protocol does
not enforce that servers stay within roots. Servers can request the list of roots from
supporting clients.

## User Interaction Model

Roots in MCP are typically exposed through workspace or project configuration interfaces.

For example, implementations could offer a workspace/project picker that allows users to
select directories and files the server should have access to. This can be combined with
automatic workspace detection from version control systems or project files.

However, implementations are free to expose roots through any interface pattern that
suits their needs—the protocol itself does not mandate any specific user
interaction model.

## Capabilities

Clients that support roots **MUST** declare the `roots` capability in
`_meta.io.modelcontextprotocol/clientCapabilities` on each request:

```json theme={null}
{
  "_meta": {
    "io.modelcontextprotocol/clientCapabilities": {
      "roots": {}
    }
  }
}
```

## Protocol Messages

### Listing Roots

To retrieve roots during the processing of a client request, servers send an `InputRequiredResult`
containing a `roots/list` request:

**Input request (delivered inside [`InputRequiredResult.inputRequests`](/specification/2026-07-28/basic/patterns/mrtr#inputrequests)):**

```json theme={null}
{
  "method": "roots/list"
}
```

**Client result (returned inside `inputResponses` on the retried request):**

```json theme={null}
{
  "roots": [
    {
      "uri": "file:///home/user/projects/myproject",
      "name": "My Project"
    }
  ]
}
```

## Message Flow

```mermaid theme={null}
sequenceDiagram
    participant Server
    participant Client

    Note over Server,Client: Initial Request
    Client->>Server: tools/call(id: 1)
    Server-->>Client: InputRequiredResult(roots/list)
    Client->>Server: tools/call(id: 2, inputResponses{key: roots} + requestState)
```

## Data Types

### Root

A root definition includes:

* `uri`: Unique identifier for the root. This **MUST** be a `file://` URI in the current
  specification.
* `name`: Optional human-readable name for display purposes.

Example roots for different use cases:

#### Project Directory

```json theme={null}
{
  "uri": "file:///home/user/projects/myproject",
  "name": "My Project"
}
```

#### Multiple Repositories

```json theme={null}
[
  {
    "uri": "file:///home/user/repos/frontend",
    "name": "Frontend Repository"
  },
  {
    "uri": "file:///home/user/repos/backend",
    "name": "Backend Repository"
  }
]
```

## Error Handling

If an error occurs, the client does not need to replay the initial call with an error message
as the server is not waiting for a response with the `InputRequiredResult` pattern.

## Security Considerations

1. Clients **MUST**:
   * Only expose roots with appropriate permissions
   * Validate all root URIs to prevent path traversal
   * Implement proper access controls
   * Monitor root accessibility

2. Servers **SHOULD**:
   * Handle cases where roots become unavailable
   * Respect root boundaries during operations
   * Validate all paths against provided roots

## Implementation Guidelines

1. Clients **SHOULD**:
   * Prompt users for consent before exposing roots to servers
   * Provide clear user interfaces for root management
   * Validate root accessibility before exposing
   * Monitor for root changes

2. Servers **SHOULD**:
   * Check for roots capability before usage
   * Respect root boundaries in operations
   * Cache root information appropriately