# Sampling
Source: https://modelcontextprotocol.io/specification/2026-07-28/client/sampling

> [!WARNING]
>
> **Deprecated**: The Sampling feature is deprecated as of protocol version
> `2026-07-28`
> ([SEP-2577](https://github.com/modelcontextprotocol/modelcontextprotocol/pull/2577)).
> Under the [feature lifecycle policy](/community/feature-lifecycle), it remains
> in the specification for at least twelve months after this revision's release
> before it becomes eligible for removal. New implementations **SHOULD NOT**
> adopt it; existing implementations **SHOULD** migrate to integrating directly
> with LLM provider APIs. See the [deprecated features
> registry](/specification/2026-07-28/deprecated).

The Model Context Protocol (MCP) provides a standardized way for servers to request LLM
sampling ("completions" or "generations") from language models via clients. This flow
allows clients to maintain control over model access, selection, and permissions while
enabling servers to leverage AI capabilities—with no server API keys necessary.
Servers can request text, audio, or image-based interactions and optionally include
context from MCP servers in their prompts.

## User Interaction Model

Sampling in MCP allows servers to implement agentic behaviors, by enabling LLM calls to
occur *nested* inside other MCP server features.

Implementations are free to expose sampling through any interface pattern that suits
their needs—the protocol itself does not mandate any specific user interaction
model.

> [!WARNING]
>
> For trust & safety and security, there **SHOULD** always
> be a human in the loop with the ability to deny sampling requests.
>
> Applications **SHOULD**:
>
> * Provide UI that makes it easy and intuitive to review sampling requests
> * Allow users to view and edit prompts before sending
> * Present generated responses for review before delivery

## Tools in Sampling

Servers can request that the client's LLM use tools during sampling by providing a `tools` array and optional `toolChoice` configuration in their sampling requests. The tool definitions in the `tools` array are scoped to the sampling request — they don't need to correspond to registered tools. This enables servers to implement agentic behaviors where the LLM can call specially designated tools, receive results, and continue the conversation - all within a single sampling request flow.

Clients **MUST** declare support for tool use via the `sampling.tools` capability to receive tool-enabled sampling requests. Servers **MUST NOT** send tool-enabled sampling requests to Clients that have not declared support for tool use via the `sampling.tools` capability.

## Capabilities

Clients that support sampling **MUST** declare the `sampling` capability in
`_meta.io.modelcontextprotocol/clientCapabilities` on each request:

**Basic sampling:**

```json theme={null}
{
  "_meta": {
    "io.modelcontextprotocol/clientCapabilities": {
      "sampling": {}
    }
  }
}
```

**With tool use support:**

```json theme={null}
{
  "_meta": {
    "io.modelcontextprotocol/clientCapabilities": {
      "sampling": {
        "tools": {}
      }
    }
  }
}
```

**With context inclusion support (deprecated):**

```json theme={null}
{
  "_meta": {
    "io.modelcontextprotocol/clientCapabilities": {
      "sampling": {
        "context": {}
      }
    }
  }
}
```

> [!NOTE]
>
> The `includeContext` parameter values `"thisServer"` and `"allServers"` are
> deprecated under the [feature lifecycle
> policy](/community/feature-lifecycle#deprecating-a-feature)
> ([SEP-2596](https://github.com/modelcontextprotocol/modelcontextprotocol/pull/2596));
> they will be removed no later than the Sampling feature itself. Servers
> **SHOULD** avoid using these values (e.g. can just omit `includeContext` since
> it defaults to `"none"`), and **SHOULD NOT** use them unless the client
> declares `sampling.context` capability. See the [deprecated features
> registry](/specification/2026-07-28/deprecated).

## Protocol Messages

### Creating Messages

To request a language model generation during the processing of a client request, servers send an `InputRequiredResult` containing a `sampling/createMessage` request:

**Input request (delivered inside [`InputRequiredResult.inputRequests`](/specification/2026-07-28/basic/patterns/mrtr#inputrequests)):**

```json theme={null}
{
  "method": "sampling/createMessage",
  "params": {
    "messages": [
      {
        "role": "user",
        "content": {
          "type": "text",
          "text": "What is the capital of France?"
        }
      }
    ],
    "modelPreferences": {
      "hints": [
        {
          "name": "claude-3-sonnet"
        }
      ],
      "costPriority": 0.3,
      "intelligencePriority": 0.8,
      "speedPriority": 0.5
    },
    "temperature": 0.1,
    "systemPrompt": "You are a helpful assistant.",
    "maxTokens": 100
  }
}
```

**Client result (returned inside `inputResponses` on the retried request):**

```json theme={null}
{
  "role": "assistant",
  "content": {
    "type": "text",
    "text": "The capital of France is Paris."
  },
  "model": "claude-3-sonnet-20240307",
  "stopReason": "endTurn"
}
```

### Sampling with Tools

The following diagram illustrates the complete flow of sampling with tools, including the multi-turn tool loop:

```mermaid theme={null}
sequenceDiagram
    participant Server
    participant Client
    participant User
    participant LLM

    Client->>Server: tools/call(id:1)
    note right of Server: Server needs more info
    Server->>Client: InputRequiredResult(<br/>sampling/createMessage<br/>(messages + tools))

    Note over Client,User: Human-in-the-loop review
    Client->>User: Present request for approval
    User-->>Client: Approve/modify

    Client->>LLM: Forward request with tools
    LLM-->>Client: Response with tool_use<br/>(stopReason: "toolUse")

    Client->>User: Present tool calls for review
    User-->>Client: Approve tool calls
    Client-->>Server: tools/call(id:2, Return tool_use response)

    Note over Server: Execute tool(s)
    Server->>Server: Run get_weather("Paris")<br/>Run get_weather("London")

    Note over Server,Client: Continue with tool results
    Server->>Client: InputRequiredResult(<br/>sampling/createMessage<br/>(history + tool_results + tools))

    Client->>User: Present continuation
    User-->>Client: Approve

    Client->>LLM: Forward with tool results
    LLM-->>Client: Final text response<br/>(stopReason: "endTurn")

    Client->>User: Present response
    User-->>Client: Approve
    Client-->>Server: tools/call(id:3, Return final response)

    Note over Server: Server processes result<br/>(may continue conversation...)
```

To request LLM generation with tool use capabilities, servers include `tools` and optionally `toolChoice` in the request:

**Input request (Server -> Client, delivered inside `InputRequiredResult.inputRequests`):**

```json theme={null}
{
  "method": "sampling/createMessage",
  "params": {
    "messages": [
      {
        "role": "user",
        "content": {
          "type": "text",
          "text": "What's the weather like in Paris and London?"
        }
      }
    ],
    "tools": [
      {
        "name": "get_weather",
        "description": "Get current weather for a city",
        "inputSchema": {
          "type": "object",
          "properties": {
            "city": {
              "type": "string",
              "description": "City name"
            }
          },
          "required": ["city"]
        }
      }
    ],
    "toolChoice": {
      "mode": "auto"
    },
    "maxTokens": 1000
  }
}
```

**Client result (Client -> Server, returned inside `inputResponses` on the retried request):**

```json theme={null}
{
  "role": "assistant",
  "content": [
    {
      "type": "tool_use",
      "id": "call_abc123",
      "name": "get_weather",
      "input": {
        "city": "Paris"
      }
    },
    {
      "type": "tool_use",
      "id": "call_def456",
      "name": "get_weather",
      "input": {
        "city": "London"
      }
    }
  ],
  "model": "claude-3-sonnet-20240307",
  "stopReason": "toolUse"
}
```

### Multi-turn Tool Loop

After receiving tool use requests from the LLM, the server typically:

1. Executes the requested tool uses.
2. Sends a new sampling request with the tool results appended
3. Receives the LLM's response (which might contain new tool uses)
4. Repeats as many times as needed (server might cap the maximum number of iterations, and e.g. pass `toolChoice: {mode: "none"}` on the last iteration to force a final result)

**Follow-up input request (Server -> Client, delivered inside `InputRequiredResult.inputRequests`) with tool results:**

```json theme={null}
{
  "method": "sampling/createMessage",
  "params": {
    "messages": [
      {
        "role": "user",
        "content": {
          "type": "text",
          "text": "What's the weather like in Paris and London?"
        }
      },
      {
        "role": "assistant",
        "content": [
          {
            "type": "tool_use",
            "id": "call_abc123",
            "name": "get_weather",
            "input": { "city": "Paris" }
          },
          {
            "type": "tool_use",
            "id": "call_def456",
            "name": "get_weather",
            "input": { "city": "London" }
          }
        ]
      },
      {
        "role": "user",
        "content": [
          {
            "type": "tool_result",
            "toolUseId": "call_abc123",
            "content": [
              {
                "type": "text",
                "text": "Weather in Paris: 18°C, partly cloudy"
              }
            ]
          },
          {
            "type": "tool_result",
            "toolUseId": "call_def456",
            "content": [
              {
                "type": "text",
                "text": "Weather in London: 15°C, rainy"
              }
            ]
          }
        ]
      }
    ],
    "tools": [
      {
        "name": "get_weather",
        "description": "Get current weather for a city",
        "inputSchema": {
          "type": "object",
          "properties": {
            "city": { "type": "string" }
          },
          "required": ["city"]
        }
      }
    ],
    "maxTokens": 1000
  }
}
```

**Final client result (Client -> Server, returned inside `inputResponses` on the retried request):**

```json theme={null}
{
  "role": "assistant",
  "content": {
    "type": "text",
    "text": "Based on the current weather data:\n\n- **Paris**: 18°C and partly cloudy - quite pleasant!\n- **London**: 15°C and rainy - you'll want an umbrella.\n\nParis has slightly warmer and drier conditions today."
  },
  "model": "claude-3-sonnet-20240307",
  "stopReason": "endTurn"
}
```

## Message Content Constraints

### Tool Result Messages

When a user message contains tool results (type: "tool_result"), it **MUST** contain ONLY tool results. Mixing tool results with other content types (text, image, audio) in the same message is not allowed.

This constraint ensures compatibility with provider APIs that use dedicated roles for tool results (e.g., OpenAI's "tool" role, Gemini's "function" role).

**Valid - single tool result:**

```json theme={null}
{
  "role": "user",
  "content": {
    "type": "tool_result",
    "toolUseId": "call_123",
    "content": [{ "type": "text", "text": "Result data" }]
  }
}
```

**Valid - multiple tool results:**

```json theme={null}
{
  "role": "user",
  "content": [
    {
      "type": "tool_result",
      "toolUseId": "call_123",
      "content": [{ "type": "text", "text": "Result 1" }]
    },
    {
      "type": "tool_result",
      "toolUseId": "call_456",
      "content": [{ "type": "text", "text": "Result 2" }]
    }
  ]
}
```

**Invalid - mixed content:**

```json theme={null}
{
  "role": "user",
  "content": [
    {
      "type": "text",
      "text": "Here are the results:"
    },
    {
      "type": "tool_result",
      "toolUseId": "call_123",
      "content": [{ "type": "text", "text": "Result data" }]
    }
  ]
}
```

### Tool Use and Result Balance

When using tool use in sampling, every assistant message containing `ToolUseContent` blocks **MUST** be followed by a user message that consists entirely of `ToolResultContent` blocks, with each tool use (e.g. with `id: $id`) matched by a corresponding tool result (with `toolUseId: $id`), before any other message.

This requirement ensures:

* Tool uses are always resolved before the conversation continues
* Provider APIs can concurrently process multiple tool uses and fetch their results in parallel
* The conversation maintains a consistent request-response pattern

**Example valid sequence:**

1. User message: "What's the weather like in Paris and London?"
2. Assistant message: `ToolUseContent` (`id: "call_abc123", name: "get_weather", input: {city: "Paris"}`) + `ToolUseContent` (`id: "call_def456", name: "get_weather", input: {city: "London"}`)
3. User message: `ToolResultContent` (`toolUseId: "call_abc123", content: "18°C, partly cloudy"`) + `ToolResultContent` (`toolUseId: "call_def456", content: "15°C, rainy"`)
4. Assistant message: Text response comparing the weather in both cities

**Invalid sequence - missing tool result:**

1. User message: "What's the weather like in Paris and London?"
2. Assistant message: `ToolUseContent` (`id: "call_abc123", name: "get_weather", input: {city: "Paris"}`) + `ToolUseContent` (`id: "call_def456", name: "get_weather", input: {city: "London"}`)
3. User message: `ToolResultContent` (`toolUseId: "call_abc123", content: "18°C, partly cloudy"`) ← Missing result for call_def456
4. Assistant message: Text response (invalid - not all tool uses were resolved)

## Cross-API Compatibility

The sampling specification is designed to work across multiple LLM provider APIs (Claude, OpenAI, Gemini, etc.). Key design decisions for compatibility:

### Message Roles

MCP uses two roles: "user" and "assistant".

Tool use requests are sent in CreateMessageResult with the "assistant" role.
Tool results are sent back in messages with the "user" role.
Messages with tool results cannot contain other kinds of content.

### Tool Choice Modes

`CreateMessageRequest.params.toolChoice` controls the tool use ability of the model:

* `{mode: "auto"}`: Model decides whether to use tools (default)
* `{mode: "required"}`: Model MUST use at least one tool before completing
* `{mode: "none"}`: Model MUST NOT use any tools

### Parallel Tool Use

MCP allows models to make multiple tool use requests in parallel (returning an array of `ToolUseContent`). All major provider APIs support this:

* **Claude**: Supports parallel tool use natively
* **OpenAI**: Supports parallel tool calls (can be disabled with `parallel_tool_calls: false`)
* **Gemini**: Supports parallel function calls natively

Implementations wrapping providers that support disabling parallel tool use MAY expose this as an extension, but it is not part of the core MCP specification.

## Message Flow

```mermaid theme={null}
sequenceDiagram
    participant Server
    participant Client
    participant User
    participant LLM

    Client->>Server: tools/call(id:1)
    note right of Server: Server needs more info
    Server->>Client: InputRequiredResult(<br/>sampling/createMessage<br/>(messages + tools))

    Note over Client,User: Human-in-the-loop review
    Client->>User: Present request for approval
    User-->>Client: Review and approve/modify

    Note over Client,LLM: Model interaction
    Client->>LLM: Forward approved request
    LLM-->>Client: Return generation

    Note over Client,User: Response review
    Client->>User: Present response for approval
    User-->>Client: Review and approve/modify

    Note over Server,Client: Replay Request with approved response
    Client-->>Server: tools/call(id:2, Return approved response)
```

## Data Types

### Messages

Sampling messages **MUST** contain a `role` field of `"user"` or `"assistant"`; and
a `content` field representing the message data.

The list of messages in a sampling request **SHOULD NOT** be retained between
separate requests.

The `content` field contains a single content block or an array of content blocks. Each
block is one of the following types, subject to the
[message content constraints](#message-content-constraints):

#### Text Content

```json theme={null}
{
  "type": "text",
  "text": "The message content"
}
```

#### Image Content

```json theme={null}
{
  "type": "image",
  "data": "base64-encoded-image-data",
  "mimeType": "image/jpeg"
}
```

#### Audio Content

```json theme={null}
{
  "type": "audio",
  "data": "base64-encoded-audio-data",
  "mimeType": "audio/wav"
}
```

#### Tool Use Content

```json theme={null}
{
  "type": "tool_use",
  "id": "call_abc123",
  "name": "get_weather",
  "input": { "city": "Paris" }
}
```

#### Tool Result Content

```json theme={null}
{
  "type": "tool_result",
  "toolUseId": "call_abc123",
  "content": [
    {
      "type": "text",
      "text": "Weather in Paris: 18°C, partly cloudy"
    }
  ]
}
```

### Model Preferences

Model selection in MCP requires careful abstraction since servers and clients may use
different AI providers with distinct model offerings. A server cannot simply request a
specific model by name since the client may not have access to that exact model or may
prefer to use a different provider's equivalent model.

To solve this, MCP implements a preference system that combines abstract capability
priorities with optional model hints:

#### Capability Priorities

Servers express their needs through three normalized priority values (0-1):

* `costPriority`: How important is minimizing costs? Higher values prefer cheaper models.
* `speedPriority`: How important is low latency? Higher values prefer faster models.
* `intelligencePriority`: How important are advanced capabilities? Higher values prefer
  more capable models.

#### Model Hints

While priorities help select models based on characteristics, `hints` allow servers to
suggest specific models or model families:

* Hints are treated as substrings that can match model names flexibly
* Multiple hints are evaluated in order of preference
* Clients **MAY** map hints to equivalent models from different providers
* Hints are advisory—clients make final model selection

For example:

```json theme={null}
{
  "hints": [
    { "name": "claude-3-sonnet" }, // Prefer Sonnet-class models
    { "name": "claude" } // Fall back to any Claude model
  ],
  "costPriority": 0.3, // Cost is less important
  "speedPriority": 0.8, // Speed is very important
  "intelligencePriority": 0.5 // Moderate capability needs
}
```

The client processes these preferences to select an appropriate model from its available
options. For instance, if the client doesn't have access to Claude models but has Gemini,
it might map the sonnet hint to `gemini-1.5-pro` based on similar capabilities.

### System Prompt

The optional `systemPrompt` field allows servers to request a specific system prompt.
The client **MAY** modify or ignore this field without communicating this to the server.

### Context Inclusion

The `includeContext` parameter requests that the client attach context information to
the prompt:

* `"none"`: No additional context.
* `"thisServer"`: Include context from the requesting server.
* `"allServers"`: Include context from all connected MCP servers.

The `"thisServer"` and `"allServers"` values are deprecated; see
[Capabilities](#capabilities).

The client **MAY** modify or ignore this field without communicating this to the server.
For example, a client could determine that respecting this field in a particular request
would require sharing sensitive information with a server, and constrain its response
accordingly.

### Sampling Parameters

LLM sampling can be fine-tuned with the following parameters:

* `temperature`: Controls randomness in model responses. Higher values produce higher randomness, and lower values produce more stable output. Valid range depends upon the model provider.
* `maxTokens`: Maximum tokens to generate; required.
* `stopSequences`: Array of sequences that stop generation.
* `metadata`: Additional provider-specific parameters.

The client **MUST** respect the `maxTokens` parameter.

The client **MAY** modify or ignore `temperature`, `stopSequences` and `metadata`. For
example, a client could use a model that does not support one or more of these parameters,
and would therefore be unable to leverage them.

### Result Fields

Sampling results will contain the following fields:

* `role`: The message role; see [Messages](#messages).

* `content`: The message content. This can be either:

  * A single content block when the response contains only one content block, such as a single text response.
  * An array of content blocks when the response contains one or more content blocks, such as multiple tool uses or mixed content.

  See [Messages](#messages) for content block types.

* `model`: The name of the model that generated the message.

* `stopReason`: The reason why sampling stopped, if known. The specification defines the following (non-exhaustive) stop reasons, although implementations **MAY** provide their own arbitrary values:
  * `"endTurn"`: The participant is yielding the conversation to the other party.
  * `"stopSequence"`: Message generation encountered one of the requested `stopSequences`.
  * `"maxTokens"`: The token limit was reached.
  * `"toolUse"`: The model wants to use one or more tools.

## Error Handling

If an error occurs or the user declines the sampling request, the client does not need to replay the initial call with an
error message, as the server is not waiting for a response with the `InputRequiredResult` pattern.

## Security Considerations

1. Clients **SHOULD** implement user approval controls
2. Both parties **SHOULD** validate message content
3. Clients **SHOULD** respect model preference hints
4. Clients **SHOULD** implement rate limiting
5. Both parties **MUST** handle sensitive data appropriately

When tools are used in sampling, additional security considerations apply:

6. Servers **MUST** ensure that when replying to a `stopReason: "toolUse"`, each `ToolUseContent` item is responded to with a `ToolResultContent` item with a matching `toolUseId`, and that the user message contains only tool results (no other content types)
7. Both parties **SHOULD** implement iteration limits for tool loops